# Changelog

This workspace contains multiple Anthropic C# SDK packages. Each package maintains its own changelog:

- **[Anthropic](src/Anthropic/CHANGELOG.md)** - Core Anthropic SDK
- **[Anthropic.Bedrock](src/Anthropic.Bedrock/CHANGELOG.md)** - Bedrock provider
- **[Anthropic.Foundry](src/Anthropic.Foundry/CHANGELOG.md)** - Foundry provider
- **[Anthropic.Vertex](src/Anthropic.Vertex/CHANGELOG.md)** - Vertex AI provider
- **[Anthropic.Aws](src/Anthropic.Aws/CHANGELOG.md)** - AWS provider
- **[Anthropic.GoogleCloud](src/Anthropic.GoogleCloud/CHANGELOG.md)** - Google Cloud provider
- **[Anthropic.Mcp](src/Anthropic.Mcp/CHANGELOG.md)** - MCP helpers

See the individual changelogs for release notes and version history for each package.
