# Working in this repository

Context for contributors (human or AI) on how this SDK is put together, plus the things reviews most often come back to. Setup instructions live in [CONTRIBUTING.md](CONTRIBUTING.md).

## Overview

- The official C#/.NET SDK for the Claude API. Much of it is generated from the OpenAPI spec, with hand-written helpers, adapters, credentials, and platform clients layered on top.
- Generated files are safe to edit. New generator output is git-merged with custom changes rather than overwriting them, so fix things where they live; a collision is just a merge conflict.
- Bugs that originate upstream are worth flagging as such even when a local patch lands first: a real API response the SDK's generated types can't deserialize or validate (a missing "required" field, an unknown enum member, a nullability mismatch) points at the OpenAPI spec, and broken generated infrastructure (retries, SSE parsing, serialization, disposal) points at the generator — fixing it there fixes every SDK.
- PRs target the default branch (`main` on the public repo). `next` belongs to release automation — don't open PRs against it or push to it; a commit that lands there outside the release flow breaks the sync. Rebase onto the current default branch before asking for review — a stale base shows up as dozens of unrelated "changed" files.
- Package versions (`VersionPrefix`, `.release-please-manifest.json`) and the per-package `src/*/CHANGELOG.md` files are written by release automation. What gets built, packed, and published is whatever is in the root `Anthropic.sln`; a new package additionally needs entries in `release-please-config.json` and the manifest, plus a line in the hand-maintained root `CHANGELOG.md` index.

## Build, test, lint

- The entry points are `./scripts/{bootstrap,build,test,format,lint}` (see CONTRIBUTING.md); `build` compiles `Anthropic.sln` and `examples/Anthropic.Examples.sln`. Run `format` and `lint` before pushing changes to C# or project files.
- Lint is `dotnet csharpier check .` (pinned version, via `dotnet tool restore`) plus `dotnet format style`/`analyzers` at info severity, so even IDE/CA suggestions fail it; CI, not a local run, is the source of truth. Prefer fixing a finding over suppressing it, and comment any suppression that's genuinely needed.
- `.cs` files use CRLF line endings (`.editorconfig`); csharpier flags LF files, which occasionally arrive via codegen, and `./scripts/format` fixes them.
- IDE churn (`.sln` header rewrites, added `this.` qualifiers, editor-specific `.gitignore` entries, whitespace-only diffs) is best reverted before committing.
- Warnings are errors and nullable reference types are on throughout `src/`. Other settings (target frameworks, `LangVersion`, `ImplicitUsings`) come from `src/Directory.Build.props` and several projects override them — `ImplicitUsings`, for instance, is off in `Anthropic` but on in most platform packages and the examples — so follow the project you're in rather than assuming.
- The libraries multi-target modern .NET plus `netstandard2.0`, so build with an SDK at least as new as the newest target framework. Tests run on .NET and on `net472`; the `net472` run is what exercises the `netstandard2.0` build (on Windows in CI), so both sides of a `#if` get tested somewhere.
- `./scripts/test` starts a Node-based mock API server first (`./scripts/mock`, port 4010, or point `TEST_API_BASE_URL` elsewhere). Only the generated `Services` tests and their `*MultiClientTest` wrappers talk to it; everything else, including the generated `Models` tests, runs without it. Live tests against real cloud providers only run with `ANTHROPIC_LIVE=1`.
- CI's `./scripts/detect-breaking-changes` compiles `main`'s generated `Services`/`Models` tests against your branch. It only sees the generated API surface, so a break in hand-written public API (helpers, adapters, credentials, platform clients) has to be called out by the author; and if the job fails the same way on the base branch without your changes, it's pre-existing drift awaiting release rather than something the PR did.
- Example projects target `net8.0`, should read credentials from the environment, and need adding to `examples/Anthropic.Examples.sln`: `./scripts/build` compiles the examples through that solution, and `./scripts/lint` fails if a project under `examples/` is missing from it. New user-facing helpers usually come with an example; user documentation lives outside this repo (see CONTRIBUTING.md), so note in the PR what needs documenting.

## Multi-targeting

- `#if NET` / `#if !NET` is the convention for TFM splits, wrapped around just the fragment that differs. The `*_OR_GREATER` symbols are easy to misjudge, so check which targets define a symbol before relying on one.
- Behaviour should be the same on every target. When an API is missing on netstandard2.0, use an equivalent that exists everywhere or add an internal shim (`src/Anthropic/Shims.cs`, `src/Anthropic/Core/HttpContentExtensions.cs`, `src/Anthropic.Bedrock/LocalShims.cs`) rather than compiling the behaviour out on one target — a guard around the missing `HttpStatusCode.TooManyRequests` once silently disabled 429 retries for every netstandard2.0 consumer, where `(HttpStatusCode)429` would have kept them.
- Polyfilled attribute/compiler types stay `internal` (public copies collide with consumers' own polyfills), and types that ship as netstandard2.0 packages (`System.Collections.Immutable`, `System.Threading.Tasks.Extensions`) are referenced rather than polyfilled. `required`, `init`, `[NotNullWhen]` and friends compile on netstandard2.0 through `Shims.cs`, which the other packages pick up by compile-linking the file — a project that doesn't link it doesn't have them.

## Code organization

- `Anthropic.Helpers` (with public sub-namespaces such as `Anthropic.Helpers.Beta` for the tool runner) is the curated helper surface users import, so new internal plumbing shouldn't be added directly to it. Cross-cutting internals go in `Anthropic.Core` (namespace and `src/Anthropic/Core/` directory; `JsonNodes`, `LazySseBody`, `StreamedToolInput` are precedents), and internals serving one feature go in an internal sub-folder/sub-namespace next to it (`Helpers/Fallbacks/*`).
- Public types placed in a namespace the SDK doesn't own (in practice `Microsoft.Extensions.AI`, MEAI) carry an `Anthropic` prefix so they can't collide with types the namespace owner adds later; `NamingConventionTest` enforces this, with `AIContentCacheExtensions` exempt because it predates the convention.
- The `Beta` prefix mirrors the API split: `client.Beta.*` services and the `Anthropic.Models.Beta.*` namespaces are the beta surface, and public helpers over beta-only types are named `Beta*`.
- A lot of hand-written logic exists twice, stable and beta (`AnthropicClientExtensions`/`AnthropicBetaClientExtensions`, `MessageContentAggregator`/`BetaMessageContentAggregator`, …), and the platform packages duplicate plumbing too (Bedrock and Vertex request validation and URL rewriting; SigV4 signing in both `Anthropic.Aws` and `Anthropic.Bedrock`). A fix usually needs applying to every copy. Sharing the *logic* through an internal helper, as `StreamedToolInput` does for the aggregators, beats maintaining parallel copies — but the stable and beta public API types themselves stay separate (no shared base types or unified models), so the two surfaces can evolve independently.
- For anything cross-SDK (environment variable and option names, header semantics, credential precedence, client-side policies like the non-streaming `max_tokens`/timeout guard, helper shapes such as aggregation returning the non-streaming `Message` type), matching the other SDKs is the default.

## Exceptions

- Everything the SDK throws on its own behalf derives from `AnthropicException` (`Anthropic.Exceptions`), so callers can catch the family in one clause:
  - `AnthropicServiceException` — the service reported an error; carries the parsed `ErrorType` (`InvalidRequestError`, `RateLimitError`, `OverloadedError`, …) when the body names one. `AnthropicApiException` is its non-2xx form, adding `StatusCode` and `ResponseBody`, and `AnthropicExceptionFactory` picks the concrete subclass by status (`AnthropicBadRequestException`, `AnthropicUnauthorizedException`, `AnthropicForbiddenException`, `AnthropicNotFoundException`, `AnthropicUnprocessableEntityException`, `AnthropicRateLimitException`, otherwise `Anthropic4xxException`/`Anthropic5xxException`, otherwise `AnthropicUnexpectedStatusCodeException`); `AnthropicSseException` is an `error` event arriving inside an otherwise successful stream.
  - `AnthropicIOException` — a transport failure wrapping the `HttpRequestException`; the client counts it as retryable.
  - `AnthropicInvalidDataException` — data that doesn't fit the models: JSON that won't deserialize, a failed `Validate()`, an absent required field, a wire shape a helper can't interpret. This is the type hand-written code throws most.
  - Plain `AnthropicException` with an actionable message for client-side configuration problems (a platform client that can't resolve a region, workspace, or credentials), and feature-specific subclasses such as `WorkloadIdentityException` where a family of failures deserves its own type.
- Deliberately outside that family: argument errors at public entry points are `ArgumentNullException`/`ArgumentException`; operations a platform client can't offer throw `NotSupportedException`; cancellation and client-side timeouts surface as `OperationCanceledException`/`TaskCanceledException`; and `BetaToolError` isn't a failure but the signal a tool implementation throws so the tool runner returns `is_error: true` content to the model.
- New code reuses these rather than adding types or throwing BCL exceptions for SDK conditions, keeps the original exception as `InnerException`, and leaves HTTP-status mapping to `AnthropicExceptionFactory`.

## Common mistakes

- **Rewriting the request to make it "work".** Don't hoist, merge, reorder, or drop parts of a request the caller built. Map inputs as-is and let the API reject what it doesn't support, so the caller gets an actionable 400 instead of silently different semantics. (Protocol translation in the platform adaptation handlers — `model` into the URL, `anthropic_version`/`anthropic_beta` into the body — is mapping, not rewriting.)
- **Inferring capabilities from model IDs.** Don't branch on model-name lists or prefixes: they go stale on the next launch and don't match Bedrock/Vertex/Foundry spellings or custom deployment names. Use an explicit option, or just send the request. (The exact-match tables mirrored verbatim from the other SDKs — the thinking-enabled deprecation warning and the non-streaming token limits — are the accepted precedents.)
- **Throwing on data the SDK doesn't recognize.** API responses can contain enum values, block types, and fields this SDK version doesn't model. Enumerate the cases you handle and pass everything else through untouched — especially in streaming and middleware code, where an exception tears down the caller's response. Compare enums as `x.Value() == Enum.Member` or `x.Raw() == "wire_value"`, never through `ToString()` (it returns JSON, quotes included), and remember `Value()` is an undefined member for values the SDK doesn't know, which can't be re-serialized.
- **Losing wire data on the way back to the API.** Models are raw-JSON-backed (`RawData`, `FromRawUnchecked`); when relaying API output into a new request, carry the raw data across rather than rebuilding from typed properties, which drops fields such as `caller`.
- **Sending `null` where the property should be omitted.** Request models are immutable — build once and use `with` for conditional additions. `Prop = cond ? value : null` is harmless on most optional properties (a `null` assignment is simply ignored there) but a trap on the ones the spec marks nullable (`ContextManagement`, `CacheControl`, `Container`, …): for those the assigned `null` is sent as `"prop": null`, which the API may treat differently from an omitted property.
- **Streaming assumptions that don't hold.**
  - Not every block has deltas: some arrive complete in `content_block_start` (`redacted_thinking`, server-tool and MCP tool *results*, and new block types keep appearing), so default to passing whole blocks through.
  - `tool_use`, `server_tool_use`, and `mcp_tool_use` start with `input: {}` and stream the real JSON as `input_json_delta` fragments, which need folding back into the block and may be truncated when the stream stops early.
  - Per-block state is keyed and flushed by the event's `Index`, not "everything accumulated so far".
  - Cumulative usage fields on `message_delta` are nullable and shouldn't overwrite `message_start` values with null.
  - Some fields only arrive as deltas, not on the start block (a thinking `signature`, for example).
- **Clobbering headers.** `anthropic-beta` and the helper-telemetry header are comma-joined sets: append and de-duplicate rather than overwrite or emit a second header line (there is an existing merge helper in `Anthropic.Core`), and keep a single `User-Agent`. When a helper or adapter emits a feature that needs a beta flag, add it automatically, merged with the caller's `Betas`.
- **Leaking first-party credentials or dropping client options in platform clients.** The Bedrock, Vertex, Foundry, AWS, and Google Cloud clients null out the base client's environment-resolved `ApiKey`/`AuthToken` so those never reach a third-party host, keep scheme, host and port (`Uri.Authority`) when rewriting URLs, honour `ClientOptions` (timeout, retries, headers) rather than `HttpClient` defaults, and use the header/scheme casing the provider expects; a new platform client needs all four.
- **Disposing things the caller still needs, and other I/O slips.** Don't dispose (or `using`) a `CancellationTokenSource`, stream, or `HttpResponseMessage` that the returned object still depends on. Reads may return fewer bytes than requested, stay async, and take the caller's `CancellationToken`; library `await`s use `.ConfigureAwait(false)`; and the only console output is the existing user-facing warnings on `Console.Error`.
- **Unverified claims about the API.** Check doc comments, exception messages, and PR text that say "the API rejects X" or "model Y requires Z" against the official Claude API docs, not a third-party page or a bug report.

## Style notes

- Type safety comes first. Bypassing the type system — null-forgiving `!`, casting around the compiler, `object`/reflection, or manipulating raw JSON where typed models exist — is occasionally necessary but usually a sign something should be restructured: pattern-match once and pass the validated value on, and capture nullable values with a pattern instead of `?.` followed by `.Value`.
- Immutable things should actually be immutable. A mutable collection exposed through a read-only interface can be cast back, so wrap it (`ReadOnlyDictionary`, as `SseAggregator` does) or use the frozen collections the models use; don't hand out references that let callers mutate state presented as fixed.
- Public entry points guard reference arguments with `ArgumentNullException` (tests pin those); past that boundary, values the signature declares non-nullable don't need re-checking. Data that turns out absent or malformed at runtime (API payloads, raw JSON, URI segments) gets a descriptive `AnthropicInvalidDataException` (see Exceptions) rather than an NRE.
- Avoid `@`-escaped identifiers (`@event` → `events`/`streamEvent`).
- A small constructor plus `required init` properties reads better than a long positional parameter list; when you hold the concrete variant type, the implicit conversions on unions and enums make `new(...)` wrappers unnecessary.
- Keyed lookups come as a pair: `TryGetX` returning `null`/`false`, and `GetX` throwing `KeyNotFoundException` via the `Try` variant.
- `sealed` unless designed for inheritance; `internal` unless deliberately public (`Anthropic`, `Anthropic.Bedrock`, and `Anthropic.Mcp` grant the test project `InternalsVisibleTo`; add it to another project if you need it); `/// <inheritdoc/>` on overrides; XML docs using `<c>`/`<see>` rather than Markdown. Changing an existing public signature is a breaking change even where `detect-breaking-changes` can't see it; an added overload usually isn't.
- Explicit `StringComparison` (ordinal for protocol tokens); LINQ set operations over hand-rolled `Contains` loops; `static readonly` for shared immutable data.
- New siblings follow the existing shape: aggregators get a `CollectAsync` extension like `SseAggregatorExtensions`, MEAI passthroughs use `AdditionalProperties[nameof(Tool.X)]`, per-content options use `anthropic:`-prefixed keys like `WithCacheControl`, and MEAI values go through `AIJsonUtilities.DefaultOptions.GetTypeInfo(...)` rather than reflection-based serialization. "How do we already do this elsewhere?" is usually the first review question.
- Comments and XML docs are welcome where they explain something non-obvious (an invariant, a wire-format reason, a race, why a `#if` split or a suppression exists) and unnecessary where they restate what the code plainly does. Capitalized sentence style.

## Tests

- A behaviour change comes with a test that fails before and passes after; new internal classes get unit tests of their own rather than only end-to-end coverage.
- Hand-written tests are plain xunit classes (arrange / act / assert) and don't inherit `TestBase`, which is the base for the generated tests. `Xunit` is a global using; async SDK calls take `TestContext.Current.CancellationToken`.
- Hand-written tests go outside `Services/` and `Models/`. Only the `*MultiClientTest` wrappers, which subclass the generated service tests, belong there. `detect-breaking-changes` compiles `main`'s copies of those two folders, not the branch's, so a test there that stops compiling can't be fixed on a branch.
- Generated `*ServiceTest` methods that have a `[Theory] + [AnthropicTestClients]` wrapper in a `*MultiClientTest` run against every client flavour and have their own `[Fact]` removed; the rest keep `[Fact]` and run once against the default client, and `[Fact(Skip = …)]` methods stay as they are (the mock can't serve those endpoints). Codegen re-adds `[Fact]` to regenerated methods, and `GeneratedTestConformanceTest` only prints a warning about that rather than failing, so re-strip them from wrapped services after a codegen update.
- MEAI adapter tests go in `AnthropicClientExtensionsTestsBase` so they run against both adapters; only flavour-specific cases live in the derived classes.
- Tests that mutate environment variables join `[Collection("EnvVarMutating")]` (defined with parallelization disabled), tests that redirect `Console.Error` share `[Collection("console stderr")]` so they don't interleave with each other, and both restore what they change.
- For request-shaping code, asserting on the exact wire request (body and headers) is what makes the test meaningful; fixtures shouldn't enshrine shapes the real API would reject. Headers captured from a real socket arrive comma-folded into one line.

## Commits and pull requests

- Conventional Commits drive release-please and the changelog (`feat(scope):`, `fix(scope):`, `chore`, `docs`, `refactor`, …).
- A `!` or `BREAKING CHANGE:` footer makes release-please cut a major version of `Anthropic` (a minor for the pre-1.0 platform packages). Major bumps are rare and a maintainer call — a small, technically-breaking change doesn't warrant one; describe the compatibility impact in the PR instead.
- One logical change per PR, against the current default branch, with formatting-only churn (line-ending fixes included) in its own commit; big mixed PRs tend to get sent back to be split.
- A good PR description says what was wrong (a short before/after helps), what changed, and what gives confidence — the failing-then-passing test plus any manual verification — and calls out behaviour changes and anything left unverified.
