## Contributing to documentation

The documentation for this SDK lives at [platform.claude.com/docs/en/api/sdks/csharp](https://platform.claude.com/docs/en/api/sdks/csharp). To suggest changes, open an issue.

## Setting up the environment

To set up the repository, run:

```sh
$ ./scripts/bootstrap
$ ./scripts/build
```

This will install required dependencies and build the SDK.

## Modifying/Adding code

Most of the SDK is generated code. Modifications to code will be persisted between generations, but may
result in merge conflicts between manual patches and changes from the generator. The generator will never
modify the contents of the `examples/` directory.

## Using the repository from source

To use a local version of this library from source in another project, add it using a directory reference:

```sh
$ dotnet add reference /path/to/sdk/src/Anthropic
```

## Formatting and linting

```sh
$ ./scripts/format
$ ./scripts/lint
```

## Running tests

```sh
$ ./scripts/test
```

## License

By contributing to this repository, you agree that your contributions are licensed under the Apache License, Version 2.0 (see [LICENSE](LICENSE)).
