# Migration guide

To upgrade to version 13 of the SDK, follow the [migration guide](https://platform.claude.com/docs/en/api/migration-2026-10-21#c#) in the Claude API docs.
