# Anthropic SDK for C#

[![NuGet Version](https://img.shields.io/nuget/v/Anthropic.svg)](https://www.nuget.org/packages/Anthropic)

> [!IMPORTANT]
> As of version 10+, the `Anthropic` package is now the official Anthropic SDK for C#. Package versions 3.X and below were previously used for the tryAGI community-built SDK, which has moved to [`tryAGI.Anthropic`](https://www.nuget.org/packages/tryagi.Anthropic/). If you need to continue using the former client in your project, update your package reference to `tryAGI.Anthropic`.

The Anthropic SDK for C# provides access to the [Claude API](https://docs.anthropic.com/en/api/) from C# applications.

## Documentation

Full documentation is available at **[platform.claude.com/docs/en/api/sdks/csharp](https://platform.claude.com/docs/en/api/sdks/csharp)**.

## Installation

```bash
dotnet add package Anthropic
```

## Getting started

```csharp
using System;
using Anthropic;
using Anthropic.Models.Messages;

AnthropicClient client = new();

MessageCreateParams parameters = new()
{
    MaxTokens = 1024,
    Messages = [new UserMessageParam("Hello, Claude")],
    Model = Model.ClaudeOpus5_6,
};

var message = await client.Messages.Create(parameters);

Console.WriteLine(message);
```

## Requirements

.NET Standard 2.0+

## Contributing

See [CONTRIBUTING.md](./CONTRIBUTING.md).

## License

This project is licensed under the Apache License, Version 2.0. See the [LICENSE](LICENSE) file for details. Versions released before the change from the MIT License, and third-party contributions merged before it, remain under the MIT License. See [LICENSE-MIT](LICENSE-MIT).
