# Review instructions

## Report these as Important, as well as functional bugs

- A violation of this repository's `CLAUDE.md`. Quote the rule
- A new public name, parameter or option that the PR description does not list
- A new hand-written public name, parameter or option with a word in the wrong
  case, unless it overrides or implements an existing one, or is the same option
  on another client. In PascalCase and camelCase:
  - An initialism must be written like a word (`ApiKey`, `AwsClient`), unless it has two letters (`IPAddress`). Write `Id` and `Ids`, even where generated code has `ID`
  - A product name that isn't an initialism must keep its capitals (`GitLab`)
- A behavior change that still applies with the PR's feature switched off
- A client-side copy of validation that the API does
- A new runtime check of an API response, including a model's tool input, or a
  new runtime type check of input the caller's types cover, even in a language
  that doesn't enforce them, where the code could go on without it. A clearer
  error for a value that would fail anyway isn't a reason, and neither is being
  more idiomatic or more robust. This rule doesn't cover a null check on an
  optional value, a value that decides a security or permission question, a tool
  runner parsing a model's tool input into the tool's declared type, or reading
  into an error body that may not be an object, where that read would otherwise
  throw, though the fields it reads still pass through as-is
- Code that validates, reorders, defaults or drops part of a request the caller
  built
- Code that fails on an enum member, union variant or field this version does
  not know
- A fix made to one copy of logic that exists more than once
- A behavior change with no test that fails before it and passes after
- A hand-written list of fields, variants or names that generated code also
  carries, where a missed member would cause a bug, with no tripwire test
- A comment that restates the code, or that runs past three lines on a symbol
  that is not public

## Don't report these

- A missing runtime check of an API response, a missing runtime type check of
  input the caller's types cover, or missing client-side validation. Don't
  suggest one as an idiom or for robustness. The exceptions are a value that
  decides a security or permission question, and reading into an error body that
  may not be an object, where that read would otherwise throw, though the fields
  it reads still pass through as-is
- What an application can do to its own process, credentials or telemetry

## This repository's own rules

The generator writes the rest of this file. Rules for reviewing this
repository's hand-written code go in this section, and a change anywhere else in
the file belongs in the generator.

### Report these as Important, as well as functional bugs

- A platform client (a class deriving from `AnthropicClient`) that lacks any of:
  `ShouldAutoResolveCredentials => false`, a `WithOptions` override that returns
  a new instance of the same class built with the same credentials, and
  `BackendAdaptationHandler` and `OpenTelemetrySource` set in both the public
  constructor and the private one `WithOptions` calls
- `.Result`, `.Wait()` or `.GetAwaiter().GetResult()` on an unfinished task,
  outside a synchronous `Stream` or `Dispose` override
- An `await` with no `.ConfigureAwait(false)` in a library project under `src/`.
  This leaves out `await foreach`, `src/Anthropic.Tests` and `examples/`

### Don't report these

- A null-forgiving `!` in `src/Anthropic.Tests`
- `#pragma warning disable CS0809` around an `[Obsolete(..., true)]` override on
  a platform client
- `JsonObject` reads and edits of wire events in
  `src/Anthropic/Helpers/Fallbacks`, which keep fields this version does not
  model
- Reading a field through `RawData`, `TryGetProperty` or another string key
  where the generated property would throw `AnthropicInvalidDataException` on an
  absent, malformed or unknown value, in code that must not throw, such as
  streaming, middleware or fallback code
- A target-framework `#if` with no `#else` that only adds an overload, or
  passes an argument `netstandard2.0` lacks
